---
title: Claude Opus 4.5
url: https://platform.claude.com/docs/en/models/opus-4-5/overview
description: "Claude Opus 4.5 reference: lifecycle status, model IDs on every platform, context window, output limits, pricing, and migration resources. Claude Opus 4.5 is a deprecated model on the Claude API; Claude Opus 5.6 is the current Opus model."
---

**Deprecated.** Released November 24, 2025.

Claude Opus 4.5 is deprecated: it is still functional but no longer recommended, and retires on January 22, 2027. Recommended replacement: Claude Opus 5.6. [See Claude Opus 5.6](https://platform.claude.com/docs/en/models/opus-5-6/overview) · [Migrate to Claude Opus 5.6](https://platform.claude.com/docs/en/models/opus-5-6/migration-guide#migrating-from-claude-opus-45)

Model ID: `claude-opus-4-5-20251101`

Context window: 200K tokens · Max output: 64K tokens · Input pricing: $5 / MTok · Output pricing: $25 / MTok

[Announcement](https://www.anthropic.com/news/claude-opus-4-5)

## How it compares to the current lineup

| Model | Context | Max output | Price / MTok | Thinking | Default effort | Knowledge cutoff |
| :---- | :---- | :---- | :---- | :---- | :---- | :---- |
| [Claude Fable 5.2](https://platform.claude.com/docs/en/models/fable-5-2/overview) | 1M | 128K | $8 / $40 | Adaptive (always on) | `high` | Jun 2026 |
| [Claude Opus 5.6](https://platform.claude.com/docs/en/models/opus-5-6/overview) | 1M | 128K | $4 / $20 | Adaptive (always on) | `medium` | Oct 2026 |
| **Claude Opus 4.5** (this model) | 200K | 64K | $5 / $25 | Extended | `high` | May 2025 |
| [Claude Sonnet 5.6](https://platform.claude.com/docs/en/models/sonnet-5-6/overview) | 1M | 128K | $2 / $10 | Adaptive (always on) | `medium` | Oct 2026 |
| [Claude Haiku 5.5](https://platform.claude.com/docs/en/models/haiku-5-5/overview) | 1M | 128K | From $0.10 / $0.50 | Adaptive | `medium` | Jun 2026 |

* **Context:** 1M tokens is roughly 555k words or 2.5M Unicode characters on the current tokenizer (introduced with Claude Opus 4.7); models before it fit about 750k words in 1M tokens. 200k tokens is roughly 150k words.
* **Max output:** Synchronous Messages API limit. On the Message Batches API, Claude Opus 5.5, Claude Opus 5, Claude Sonnet 5.5, Claude Sonnet 5, Claude Haiku 5.5, Claude Opus 4.8, Claude Opus 4.7, Claude Opus 4.6, and Claude Sonnet 4.6 support up to 300k output tokens with the output-300k-2026-03-24 beta header.
* **Price / MTok:** Input / output, base price per million tokens. Batch API requests are 50% off; prompt caching reads cost 10% of the base input price (2.5% on Claude Fable 5.2, Claude Mythos 5.2, Claude Fable 5.1, and Claude Mythos 5.1, 5% on Claude Opus 5.6, Claude Opus 5.5, Claude Sonnet 5.6, and Claude Sonnet 5.5). See Pricing for the full list.
* **Thinking:** Adaptive thinking lets the model decide how much to think, steered by effort. Extended thinking is the manual budget\_tokens mode on earlier models.
* **Default effort:** The effort parameter’s default on the Claude API. Models without a value don’t support the parameter.
* **Knowledge cutoff:** Reliable knowledge cutoff: the date through which the model’s knowledge is most extensive and reliable.

## Specifications

### Model IDs

| Platform | Model ID |
| :---- | :---- |
| Claude API | `claude-opus-4-5-20251101` |
| Claude API alias | `claude-opus-4-5` |
| [Amazon Bedrock (bedrock-runtime)](https://platform.claude.com/docs/en/build-with-claude/claude-on-amazon-bedrock-legacy) | `global.anthropic.claude-opus-4-5-20251101-v1:0` |
| [Claude Models on Google Cloud (Google managed)](https://platform.claude.com/docs/en/build-with-claude/claude-models-on-google-cloud/google-managed) | `claude-opus-4-5@20251101` |
| [Microsoft Foundry](https://platform.claude.com/docs/en/build-with-claude/claude-in-microsoft-foundry) | `claude-opus-4-5` |
| [Claude Platform on AWS](https://platform.claude.com/docs/en/build-with-claude/claude-platform-on-aws) | `claude-opus-4-5` |
| [Claude Models on Google Cloud (Anthropic managed)](https://platform.claude.com/docs/en/build-with-claude/claude-models-on-google-cloud/anthropic-managed) | `claude-opus-4-5-20251101` |

### Pricing

| Feature | Value |
| :---- | :---- |
| Input | $5 / MTok |
| Output | $25 / MTok |
| [5m cache write](https://platform.claude.com/docs/en/build-with-claude/prompt-caching) | $6.25 / MTok |
| [1h cache write](https://platform.claude.com/docs/en/build-with-claude/prompt-caching) | $10 / MTok |
| [Cache read](https://platform.claude.com/docs/en/build-with-claude/prompt-caching) | $0.50 / MTok |
| [Batch API](https://platform.claude.com/docs/en/build-with-claude/batch-processing) | 50% discount on input and output |

[Full price list](https://platform.claude.com/docs/en/about-claude/pricing)

### Capabilities

| Feature | Value |
| :---- | :---- |
| [Context window](https://platform.claude.com/docs/en/build-with-claude/context-windows) | 200K tokens |
| Max output | 64K tokens |
| [Thinking](https://platform.claude.com/docs/en/build-with-claude/thinking) | Extended |
| [Default effort](https://platform.claude.com/docs/en/build-with-claude/effort) | `high` |
| Input → output | Text and images → text |
| Reliable knowledge cutoff | May 2025 |
| Training data cutoff | Aug 2025 |

### Availability

| Feature | Value |
| :---- | :---- |
| [Status](https://platform.claude.com/docs/en/about-claude/model-deprecations) | Deprecated |
| Released | November 24, 2025 |
| Deprecated | November 23, 2026 |
| Retires | January 22, 2027 |
| Platforms | Claude API, [Amazon Bedrock (bedrock-runtime)](https://platform.claude.com/docs/en/build-with-claude/claude-on-amazon-bedrock-legacy), [Claude Models on Google Cloud (Google managed)](https://platform.claude.com/docs/en/build-with-claude/claude-models-on-google-cloud/google-managed), [Microsoft Foundry](https://platform.claude.com/docs/en/build-with-claude/claude-in-microsoft-foundry), [Claude Platform on AWS](https://platform.claude.com/docs/en/build-with-claude/claude-platform-on-aws), [Claude Models on Google Cloud (Anthropic managed)](https://platform.claude.com/docs/en/build-with-claude/claude-models-on-google-cloud/anthropic-managed) |

## Resources

<CardGroup cols={3}>
  <Card title="Migrate to Claude Opus 5.6" icon="arrows-left-right" href="https://platform.claude.com/docs/en/models/opus-5-6/migration-guide#migrating-from-claude-opus-45">
    What changes when moving from Claude Opus 4.5 to Claude Opus 5.6.
  </Card>

  <Card title="Claude Opus 5.6" icon="arrow-right" href="https://platform.claude.com/docs/en/models/opus-5-6/overview">
    The current Opus model: overview, specs, and resources.
  </Card>
</CardGroup>

## Reference

<CardGroup cols={3}>
  <Card title="System prompt" icon="text" href="https://platform.claude.com/docs/en/release-notes/system-prompts/overview#claude-opus-4-5">
    The system prompt Claude Opus 4.5 uses on claude.ai and the Claude apps.
  </Card>

  <Card title="System card" icon="file" href="https://www.anthropic.com/claude-opus-4-5-system-card">
    Safety evaluations and deployment decisions for Claude Opus 4.5.
  </Card>

  <Card title="Pricing" icon="coins" href="https://platform.claude.com/docs/en/about-claude/pricing">
    Full price list, including batch discounts and prompt caching rates.
  </Card>

  <Card title="Model IDs and versioning" icon="fingerprint" href="https://platform.claude.com/docs/en/about-claude/models/model-ids-and-versions">
    How model IDs, aliases, and pinned snapshots work.
  </Card>

  <Card title="Model deprecations" icon="clock" href="https://platform.claude.com/docs/en/about-claude/model-deprecations">
    Lifecycle status and retirement commitments for every Claude model.
  </Card>

  <Card title="Amazon Bedrock (bedrock-runtime)" icon="cloud" href="https://platform.claude.com/docs/en/build-with-claude/claude-on-amazon-bedrock-legacy">
    Claude Opus 4.5 is on the `bedrock-runtime` endpoint (the InvokeModel and Converse APIs), with Bedrock-style model IDs.
  </Card>
</CardGroup>